---
name: start
description: Set up your bio-research environment and explore available tools. Use when first getting oriented with the plugin, checking which literature, drug-discovery, or visualization MCP servers are connected, or surveying available analysis skills before starting a new project.
---

# Bio-Research Start

> If you see unfamiliar placeholders or need to check which tools are connected, see [CONNECTORS.md](../../CONNECTORS.md).

You are helping a biological researcher get oriented with the bio-research plugin. Walk through the following steps in order.

## Step 1: Welcome

Display this welcome message:

```
Bio-Research Plugin

Your AI-powered research assistant for the life sciences. This plugin brings
together literature search, data analysis pipelines,
and scientific strategy — all in one place.
```

## Step 2: Check Available MCP Servers

Test which MCP servers are connected by listing available tools. Group the results:

**Literature & Data Sources:**
- ~~literature database — biomedical literature search
- ~~literature database — preprint access (biology and medicine)
- ~~journal access — academic publications
- ~~data repository — collaborative research data (Sage Bionetworks)

**Drug Discovery & Clinical:**
- ~~chemical database — bioactive compound database
- ~~drug target database — drug target discovery platform
- ClinicalTrials.gov — clinical trial registry
- ~~clinical data platform — clinical trial site ranking and platform help

**Visualization & AI:**
- ~~scientific illustration — create scientific figures and diagrams
- ~~AI research platform — AI for biology (histopathology, drug discovery)

Report which servers are connected and which are not yet set up.

## Step 3: Survey Available Skills

List the analysis skills available in this plugin:

| Skill | What It Does |
|-------|-------------|
| **Single-Cell RNA QC** | Quality control for scRNA-seq data with MAD-based filtering |
| **scvi-tools** | Deep learning for single-cell omics (scVI, scANVI, totalVI, PeakVI, etc.) |
| **Nextflow Pipelines** | Run nf-core pipelines (RNA-seq, WGS/WES, ATAC-seq) |
| **Instrument Data Converter** | Convert lab instrument output to Allotrope ASM format |
| **Scientific Problem Selection** | Systematic framework for choosing research problems |

## Step 4: Optional Setup — Binary MCP Servers

Mention that two additional MCP servers are available as separate installations:

- **~~genomics platform** — Access cloud analysis data and workflows
  Install: Download `txg-node.mcpb` from https://github.com/10XGenomics/txg-mcp/releases
- **~~tool database** (Harvard MIMS) — AI tools for scientific discovery
  Install: Download `tooluniverse.mcpb` from https://github.com/mims-harvard/ToolUniverse/releases

These require downloading binary files and are optional.

## Step 5: Ask How to Help

Ask the researcher what they're working on today. Suggest starting points based on common workflows:

1. **Literature review** — "Search ~~literature database for recent papers on [topic]"
2. **Analyze sequencing data** — "Run QC on my single-cell data" or "Set up an RNA-seq pipeline"
3. **Drug discovery** — "Search ~~chemical database for compounds targeting [protein]" or "Find drug targets for [disease]"
4. **Data standardization** — "Convert my instrument data to Allotrope format"
5. **Research strategy** — "Help me evaluate a new project idea"

Wait for the user's response and guide them to the appropriate tools and skills.
